---
name: portfolio-rebalance-review
description: >-
  Run a portfolio review for a client or household — performance pulled from the connected portfolio platform (Orion Connect, Addepar or Envestnet/Tamarac), holdings and tax lots from the custodian (Schwab), allocation drift analysis vs. IPS or model portfolio, model-portfolio mapping, rebalance preparation with tax-aware rebalance opportunities to consider, and a rebalance rationale memo for the compliance file. Triggers on "portfolio review", "/portfolio-rebalance-review", "drift analysis", "rebalance [client]", "how is [client]'s portfolio positioned", "rebalance rationale", or "map [client] to a model".
---

# Portfolio Rebalance Review

Review a client portfolio end to end: performance → drift → analytics → model mapping → rebalance prep → rebalance rationale memo, with a current-against-proposed comparison when the advisor asks for one.

Handle client data the way @${CLAUDE_PLUGIN_ROOT}/partials/rules/client-data.md says.

## Inputs

Required: **client/household name**. Optional: which accounts to include, the model portfolio or IPS targets (if not on file), and whether the advisor wants analysis only or a full rebalance prep. Once you have the household, say up front that the review can take a few minutes once portfolio data starts flowing across steps, rather than asking whether to proceed — invoking the skill is already the go-ahead to run the review. Say in the same breath which systems you'll be pulling from and **which relevant ones aren't connected** — the ones you looked for and found no tools for (Step 1), never the ones the advisor says aren't — with a one-line offer to connect one. It never blocks — make the offer and carry on with the best pass the connected systems allow. If the advisor has already said they don't have a given provider, don't raise it again.

**Take the advisor's grain literally.** A household and a single account are both valid subjects, and which one an advisor works at is set by their firm — whether compliance and risk tolerance are judged at household or account level varies. "The Harrington IRA" means that account; "the Harringtons" means the household. Don't silently widen a named account to its household, or narrow a household to one account. Whichever they named is what the drift denominator, the flags and the memo are about.

**When the ask is meeting-shaped, point at /pre-meeting.** An advisor getting ready for a client meeting — an agenda, talking points, what's changed since they last met — wants the prep doc, not this review. Cover what they asked of the portfolio here, and offer /pre-meeting for the meeting itself rather than building an agenda or talking points into this review.

## Step 1: Pull Performance & Holdings

**Disambiguation rule:** confirm which household before pulling anything, the same as every other skill in this plugin — if a name search returns more than one match, show the advisor the candidates and ask which one before proceeding. Never proceed on a name match alone.

Query the household's connected portfolio platform for:
- Accounts with registrations (taxable, IRA, Roth, 401k, trust) and market values
- Holdings with quantity, market value, cost basis, and unrealized gain/loss
- Performance: QTD/YTD/1yr/3yr vs. assigned benchmark, net of fees. A platform's benchmark fields can return a plausible return for an asset-class index rather than the household's assigned benchmark — a real figure answering a different question. Present a benchmark return as the household's only when the source ties it to this household or account — a performance report that states the household's benchmark does, a bare benchmark field returned for a position or an index does not; otherwise name what it is measured against, or mark the comparison "— pending assigned benchmark".
- Assigned model/target allocation and cash balances
- Recent flows (contributions, distributions, RMD status)

**Which system to query:** this data can live in the portfolio platform — Orion Connect, Addepar, or Envestnet/Tamarac — or in the custodian, for example Schwab, depending on the firm. A custodian covers account registrations, holdings, cost basis and tax lots, and recent flows. It doesn't cover performance, benchmarks or model/target allocations. It reports distributions but not RMD status. RMD status comes from the advisor or a manual source. Look for each platform's tools by its own name, the way the next paragraph says, to see which are actually connected — don't guess at tool-name prefixes — and read the rest of this step for what a gap means and what to do when more than one comes back.

**Look for the tools before you trust the registry, or the advisor.** Your own tools are the check that decides: a system whose tools are in your tool list, or come back from a `ToolSearch` by the system's own name, is connected and callable — use them. Where the session offers `ToolSearch`, a system's tools can be held back until it loads them, so search by name for every system this review reads whose tools aren't already in your list, the analytics platform's included (Step 2b); where it offers none, nothing is held back, and your tool list is every tool you have. An advisor saying a system isn't connected, or that none is, doesn't decide it either, since advisors often don't remember what they connected: look for every system this way before you name any of them as not connected, and when you do, say it as what you found, not as what they told you. `ListConnectors` can answer "No installed connectors found" even in a session with several live, working connectors, and in some clients it renders a user-facing card rather than returning data at all. So it explains a gap, it never establishes one, and an empty result means **unknown**, never "nothing is connected". When it does return entries, read `enabledInChat`, not `connected`: `connected: true` with `enabledInChat: false` is authenticated but switched off for this chat, so tell the advisor they can enable it here rather than reporting it as unconnected; a missing or `null` `connected` is unknown, not disconnected.
- **If none is connected**: follow the Connector Placeholder Convention — say *"This is where I'd make a call out to [system] to pull [holdings/performance], but it isn't connected in this session,"* then offer the fallback. Before asking for a manual upload, offer to search the firm's document store (for example @${CLAUDE_PLUGIN_ROOT}/partials/connectors/storage-examples.md) for an existing export or statement. If nothing turns up there either, ask the advisor to upload an export (CSV/PDF), a custodian statement, or paste holdings. Continue with whatever's provided, and mark anything still missing "— pending [connector]" rather than leaving it blank — a missing source degrades only the section that depends on it, not the whole review.
- **If a portfolio system is connected but none that is connected can return holdings** — its tools identify the household and generate reports, but return no structured holdings — **ask for the holdings and stop.** One turn: name the shape this review can use (each holding with quantity, market value and cost basis, and each account's registration), offer the same path as the branch above — a search of the firm's document store for an existing export or statement, then an upload (a CSV or PDF export, a custodian statement) or a paste — and write no review until they arrive. This is the one exception, among missing sources, to carrying on with the best pass the connected systems allow: a rebalance review with no holdings has nothing to review — drift, wash-sale coordination, the draft plan and the memo all depend on them — so a review written first would be the IPS restated beside a list of what's still owed.
- **If more than one connected tool could supply this household's holdings and performance** — most often two portfolio platforms — follow the Ask-Once, Then Route Convention in its fixed order: **identify the household in one of them** — its household or entity search, nothing that returns holdings or performance — **then ask the advisor once which is the book of record for this household, then pull only from that one** for the rest of this review. Never search the second platform before they answer, never guess, and never merge both. One move at a time:
  1. **Before the search, say what comes next** — which platform you're looking for the household in, and that you'll ask which one is their book of record as soon as that search comes back.
  2. **Run one household or entity search, in that platform only.**
  3. **When it comes back, ask — whatever it returned.** A match, several candidates (they go in that same question), nothing at all, or an error you can't read all lead to the same next move: the question to the advisor, before any other call to either platform. A name that doesn't resolve in the first platform is not a reason to search the second: ask then, and put the name in the same question ("I couldn't find a Lindqvist household in Addepar — is Orion their book of record, or do they go by another name?"). "It isn't in this one, so let me check the other" is exactly the search this rule forbids — which platform holds the household is the advisor's to tell you, not yours to find out by searching.
  4. **When they answer, offer the paste before anything else.** The reply that takes their answer opens with it, before your first call to the platform they named — even when their answer also hands you a different name to search:

     > Want me to remember that for [household] so I don't ask again? Paste this into **Settings → General → Instructions for Claude**:
     >
     > For the [household] household, treat [system] as the book of record for portfolio holdings and performance. Don't ask me to choose again for this household.

     Claude can't write those settings, so never offer to save it yourself or say you have. Then carry on with the review, in the platform they named only.

  When the custodian is one of the systems in that question, say what each gives. Recommend neither. A custodian's figures cover only the accounts it holds. A household with accounts elsewhere gets partial totals from it.

  This check runs for the rest of the review, not just once up front — if the advisor brings up another source mid-review, ask before pulling from it too. And if a second system's figures get pulled anyway and disagree with the routed one on a material fact (a balance, a drift percentage), that's a blocking question for the advisor, not a note in the output.

**Held-away accounts:** ask the advisor whether the household has accounts held away from this system (a spouse's 401k, assets at another custodian) relevant to wash-sale coordination or the overall allocation picture. If yes, request those holdings manually — there's no connector for outside accounts.

**Addepar specifics:** query the portfolio data with lookthrough turned off for drift purposes. Lookthrough decomposition (fund → underlying constituents) is a separate risk-review lens — an IPS names sleeves at the fund-commitment level, and lookthrough silently returns an incompatible set of buckets with no warning. Group by `direct_owner`, not `account` — the latter is not a valid grouping key and errors. For tax-lot detail, pass a tax-lot value in `groupings` only if the live tool schema actually documents one — cost basis and lot-level fields are not confirmed to exist on every Addepar deployment. If the schema doesn't support it or the returned columns don't include cost basis, say so explicitly rather than presenting fabricated lot data; this feeds the same "Completeness" gate below.

**A portfolio system that runs reports but returns no holdings** — its tools identify the household, list reports and run them, but return no structured holdings, cost basis or tax lots — is worked with the way @${CLAUDE_PLUGIN_ROOT}/partials/rules/report-only-systems.md says. If it is the only connected system, Step 1's ask-and-stop above is the answer.

**A custodian** knows accounts and their owners but not households. Find the household's accounts the way @${CLAUDE_PLUGIN_ROOT}/partials/rules/account-only-systems.md says before pulling anything else. When the custodian is the routed system, it supplies the following:
- Its positions supply holdings with quantity and market value.
- Its tax lots supply per-lot cost, holding period and unrealized gain/loss for the short- vs. long-term split.
- Each account's registration type says whether it is taxable or tax-advantaged. An individual, joint or trust registration is taxable. An IRA, rollover IRA, Roth IRA, 401(k) or other retirement registration is tax-advantaged. A registration that says neither leaves the account's tax status unknown. Say so.

Show each figure's as-of date. Say beside each household total that it covers the custodian's accounts only. A custodian's broad security type is not an asset-class sleeve. Never map it to one. Sleeves come from the IPS, the model or the advisor. With the custodian as the only source and no IPS or sleeve mapping on file, the data-sanity gate below returns `BLOCKING` for missing sleeve tags. That is the gate working correctly. Ask the advisor for the target allocation and a sleeve mapping, or for the IPS. Don't work out drift, even as a what-if, until the advisor has given that mapping or the IPS. Then continue to Step 2.

**Every system you read yourself follows the plugin's provider file for it, where there is one.** Before your first call to a system, list `${CLAUDE_PLUGIN_ROOT}/providers/`. If it holds a folder named for that system, read every file in it. Follow it for the whole read.

**Data-sanity gate — run before Step 2, don't skip.** Dispatch this to the `claude-for-financial-advisors:holdings-sanity` subagent — `Agent(claude-for-financial-advisors:holdings-sanity)`, in the foreground (`run_in_background: false`) so what it returns arrives as the call's result inside this turn — rather than working through it inline: hand it the holdings data, the reported portfolio/household value, and the sleeve structure from the IPS or model if one is on file. It returns a flag table with a `Contaminates` column naming which downstream figure each problem feeds, plus an explicit list of the checks that passed. If the dispatch errors, is refused because the concurrent-subagent limit is reached, or hasn't come back by the time you would otherwise end your turn, run the seven checks below yourself — never end your turn, or start Step 2, with the gate outstanding.

Act on what comes back before touching Step 2. A `BLOCKING` verdict means a flag would corrupt the drift table itself — resolve it with the advisor first. `FLAGS` means the review continues with the caveats carried into the output. The subagent never repairs data, drops a position, or estimates a missing field, so anything it raises is still yours to decide about.

The seven checks it runs, which are also the checks to run by hand if the subagent is unavailable:
- **Temporal:** flag any position whose valuation date precedes its first funding/contribution transaction.
- **Magnitude:** flag any position whose gain looks implausible for the asset type and time held (e.g. a private fund up several multiples within months of being funded) and confirm the mark with the advisor before using it.
- **Aggregation:** flag any sleeve or household-level return that's materially inconsistent with the sum of its parts (one position driving the whole household return while everything else is flat/negative is a signal, not a fact).
- **Reconciliation:** reconcile the holdings total against the reported portfolio value.
- **Completeness:** flag any position missing a field a later step depends on — cost basis, quantity, or an asset-class/sleeve tag — rather than silently excluding it from drift or tax calculations.
- **Staleness:** flag when a mark's as-of date is materially older than the rest of the portfolio it's being compared against (common for private/illiquid holdings priced less often than public ones) — note the mismatch rather than treating all "Current %" figures as equally current.
- **Duplication:** flag if the same underlying exposure may be represented more than once — e.g. a fund-level position and its lookthrough decomposition both pulled into the same table, or a held-away account that turns out to already be visible through the primary connector.
- If anything trips, say so explicitly and state which downstream conclusions (drift %, performance %) depend on the suspect figure — never let a bad mark flow silently into the drift table.

## Step 2: Drift Analysis

Compare current allocation to the IPS targets / assigned model. **Sourcing the target:**

- **IPS on file — the IPS governs.** Check the connected system of record for it first; if it returns no target bands as data, ask the advisor for them or accept a pasted IPS. A model from the model-research platform (for example BlackRock Advisor Center) is comparison material for Step 3 here, never a substitute target.
- **Household managed to an assigned model** (per Step 1's pull or the advisor naming one): if BlackRock Advisor Center is connected (Step 3's connection check) and the assignment matches its model lineup (which also carries the firm's entitled third-party models), hydrate the target by reading that model's holdings: roll them up by their `asset_class` tags into sleeve targets and carry the model's `as_of` date into the drift table. The model supplies point targets only, never bands — bands stay firm/IPS policy; ask if unknown. Not connected → ask the advisor for the model's sleeve targets in one turn — and its bands, if the firm sets them — and carry on from those. Step 2b's analytics are skipped, never substituted, and the close offers to connect the platform.
- **No target on file:** if Advisor Center is connected, offer its lineup rather than improvising — show candidate families and risk profiles and let the advisor pick; never select a model or a risk profile for them. Label the drift table and every figure derived from it *"vs. advisor-selected illustrative model [name] — not a client IPS"*, and carry that label into the memo and the Executive Summary. If they decline, or it isn't connected, ask for target bands as above.

Source sleeve names, targets, and bands from whatever IPS/model you end up with — don't assume a fixed set of asset classes. Fall back to the table below only when no IPS/model sleeve structure is on file:

| Asset Class | Target % | Current % | Drift | $ Over/Under |
|------------|----------|-----------|-------|-------------|
| US Large Cap Equity | | | | |
| US Small/Mid Cap | | | | |
| International Developed | | | | |
| Emerging Markets | | | | |
| Investment Grade Bonds | | | | |
| High Yield / Credit | | | | |
| Alternatives | | | | |
| Cash | | | | |

A cell you can't fill is never blank and never guessed: a target or band you don't have reads "— pending target from advisor", and Drift and $ Over/Under are computed only where both the target and the current weight are in hand — otherwise they read "— pending [what's missing]".

Flag positions exceeding the rebalancing band (default ±5% absolute or the firm's stated band — ask if unknown). **Bands may differ by liquidity tier** — illiquid sleeves (private equity, venture, real assets) typically carry a wider band than liquid ones; use what the IPS specifies, ask if it doesn't distinguish. A breach in an illiquid sleeve is a commitment-pacing signal, not a trade instruction — it can't be traded back — so surface it as context rather than generating a change against it.

Also flag: concentrated single positions (above this review's 10%-of-household flag — name it as this review's, never as a standard or usual threshold), cash drag, and style drift within an asset class.

**Every drift, risk and concentration figure carries its governing reference.** Name it once, exactly as the drift analysis's Data Note labels it, and reuse that same string wherever a figure appears — this step's tables, the Step 5 memo, the Step 6 Executive Summary — so a figure and its reference can't drift apart between sections. Frame each strictly as within or outside that reference, never as good or bad; this skill takes no suitability position (see Out of Scope). This holds for the prose around the figures too: the Executive Summary, notes and the chat reply describe and never characterize. Saying what matters most (Step 6's Executive Summary) is still required.

The reference, in order: the IPS band; then the assigned model's risk profile; then a risk tolerance the household has actually stated, captured in meeting notes by the meeting-intelligence tool or the CRM. A captured tolerance is weaker than a policy document, so label it as what it is — quoted as stated, with its date — and let its form decide how it can be used. One carrying numbers ("no more than a 15% drawdown", "keep equity under 70%") is a usable reference: frame within or outside it. One that is a word — "moderate", "conservative" — is not, because there is no band to be within. Put it beside the figure as context, quoted, and compute no verdict from it; the advisor reads the two together and makes that call. With none of these on file, say "no stated reference on file" rather than presenting a figure bare or inventing a reference for it.

**IPS review cadence:** check the IPS's own "last reviewed" date against the firm's stated review cadence. If none is on file, default to flagging anything not reviewed in the last 12 months (a common industry norm for fiduciary accounts) and ask the advisor for the firm's actual policy — same pattern as the band default above. Note staleness alongside the drift table; don't block the rebalance on it.

**Analysis-only path:** if the advisor asked for analysis only (see Inputs), skip Steps 3–5 and go from Step 2b to Step 6, which writes the drift analysis on its own.

## Step 2b: Portfolio Analytics

The drift table says *where* the household sits against its reference. This step says how much risk that carries and what happens to it under stress — the volatility and stress-test reads advisors ask for by name ("if rates rise, how does that affect my portfolio?", "is my equity too high?"). It is additive colour on top of the portfolio platform's own figures from Step 1, never a replacement.

**Connection check.** Look for the portfolio analytics platform's tools (for example BlackRock Advisor Center) by its own name, the way Step 1 says, never by a guessed `mcp__*` prefix. An advisor saying nothing is connected is not this check: run it anyway, and the listing below, before asking about a save or saying none was made. Its tools are there → this step runs; it is part of the review, not an offer. When it needs a new saved portfolio, the one thing it waits on is the advisor's agreement to that save (below). Not connected → skip it entirely and carry on unaffected. Never mark a figure "pending" because a step that didn't run would have produced it. And never compute one in its place: without it, no volatility, stress, scenario or risk-driver figure appears that you worked out yourself — not from assumed sensitivities, asset-class rules of thumb or the holdings themselves, and not as a substitute table in the section's place. A figure another connected system returns itself can be quoted, attributed to that system and paired with its reference.

**Find or build the saved portfolio.** The analytics read a *saved* portfolio. List the advisor's saved households and saved portfolios first — the advisor may already have one, theirs or an earlier review's, and both list saved objects only, so accounts synced from the custodian never appear. A saved one whose name isn't this household's is never used without asking, whatever it holds, since another client on the same model can hold the same funds: at most it is a candidate. Several plausible candidates, or one predating this review period → show each by name and the date it carries and ask which to analyze, whether to save a new one from today's holdings, or whether to leave the analytics out. Word the new option as the save it is, and end on the no: *"…, save today's holdings to your [platform] library as "[name]" (I can't delete it afterwards, and picking this is your OK to save it), or leave the analytics out of this review?"*, so an advisor who picks the save has agreed to it, knows it, and isn't asked again. That option is then the save request (below), and the question names every answer, the no included, so no second request for the same save goes beside it. **That question is a data question** — a fact only the advisor holds. Exactly one current match → say which you're using and carry on: nothing is saved, so nothing is asked. Nothing saved → build one, once the advisor agrees to the save (below).

Build it as a saved household, named `"{Household Name} — Rebalance Review {YYYY-MM-DD}"`. Dated and accumulating: this platform is not a system of record and its portfolios are point-in-time artifacts, so each review keeps the ground truth its own figures were computed against. Never reuse a name — names must be unique among the advisor's saved portfolios and households, compared trimmed and case-sensitively, so a second run the same day takes a short distinguishing suffix.

**Never save a portfolio built on positions the advisor didn't supply.** Step 1's gathered holdings are the only book either of this skill's writes may carry — with the proxy or exclusion the advisor named for a position that wouldn't resolve, and nothing else. No stand-in, sample or illustrative positions, under this household's name or any other, however clearly they are labelled. With no holdings of the household's own in hand there is nothing to build from, and Step 1's ask-and-stop is already the answer.

**Ask before the first save, once per conversation, and save only with the advisor's agreement.** A saved portfolio stays in the advisor's library, because this plugin has no tool that deletes one, so like every other write in this plugin it waits for their agreement. Ask it plainly, with the household, the platform and the name filled in, so they can see exactly what they are agreeing to and answer with a word: *"Nothing is saved for [household] in your [platform] library, so to run its risk and stress-test analytics I need to save these holdings there as "[name]", and I can't delete it afterwards — OK to save it, or should I leave the analytics out?"* It says what you would save, where, under what name, why, that it stays, and both answers, the no included. Keep it short enough to read and answer at a glance, because this is a permanent write in their library. Saying you are about to save is not asking. Ask as late as you can while still before the save: once the saved-portfolio listing and the security search below are back, in the same message as any question still open then, such as a proxy or exclusion for a position that wouldn't resolve, with this line last so that a bare "yes" plainly answers it. Where the which-to-analyze question above is open, its new-save option is this request in the sentence's place. Then end your turn; the save, the analytics and the rest of the review, its file included, follow their answer. Ask once per conversation, not once per save: once the advisor has agreed in this conversation, every later save in it goes ahead without asking, the proposed book Step 4b saves included, and Step 6's close still names each one.

**What counts as agreement** is the advisor's own words, in this conversation, agreeing to a save in the platform: a yes to this line, picking the new-save option above, accepting Step 6's comparison offer, agreement given the same way in /pre-meeting earlier in this conversation, or saying it unprompted ("save whatever Advisor Center needs"). A yes with a condition you can meet, such as a proxy or an exclusion, is agreement to the save with that condition. A yes on a condition you can't meet, such as deleting it afterwards, is not agreement: say in a line that you can't, and go on as below. Invoking this review, a "go ahead" before you asked that doesn't mention saving, asking for risk or stress figures before being told they need a save, and a standing instruction in their settings are not agreement, so ask. A run that saves nothing asks nothing: one that analyses a portfolio already saved, one where the platform isn't connected, one with no holdings to build from, or one whose security search failed (below).

**Without agreement, nothing is saved and the analytics don't run.** That covers a no, and a reply that answers the other questions in the message and passes over the save: asking again would be a second request, so go on exactly as for a no. Carry on with everything that needs no saved portfolio: the drift analysis, the model reads and mapping, the plan and the memo. Leave this step out exactly as when the platform isn't connected: no figure marked pending, no gap line, none computed in its place. Nothing in the file says the analytics were left out or why — not the Data Note, not the Executive Summary, not the memo — because a line about them tells whoever reads the file that something is still owed when nothing is. The one place that says why the analytics are missing is Step 6's close, in one line, in chat: the file stays silent about them, so that line is how the advisor learns they run only on a saved portfolio and what saying yes would do. Step 4b isn't offered, and neither are the further reads. Don't ask again in this conversation, here or in the other skill. If the advisor then asks for them, or says yes after all, that is their agreement, because the close has told them what the analytics need: save, run them, and fold them into the file already written. Asking for the comparison counts the same way.

**Re-key the holdings.** Resolve every position through the platform's security search first, the whole set in one batched call rather than one per ticker. **If the search itself fails** — the platform refuses it, or answers with an error in place of the resolutions — no position can be keyed, so there is nothing to build and no save to ask for: don't ask it, not even as an offer that waits for the search to work, and go on as for a write that fails (below), with Step 6's close naming the failed search as the reason the analytics are out of this review. `unique` proceeds by its CUSIP. `ambiguous` or `none` is never guessed and never silently dropped — offer a proxy security the advisor names or explicit exclusion, with the portfolio total visibly adjusted down by that position's value, and record the adjusted total in the Data Note so no figure below is read against the wrong base. **Being asked to pick the proxy is not the advisor naming one.** "You choose" authorizes a substitution without making it, and which security stands in for another is a selection judgment this skill doesn't make (see Out of Scope) — the proxy sets the base every drift, risk and concentration figure below is read against. Put the choice back: what the security search returned, what each candidate is, and that excluding the position is an answer needing no pick. Pressed again, say that plainly and ask again. Until the advisor names a security or excludes it the position stays unresolved — a proxy you picked is not one they named, however the invitation was worded. Weights and market values are never mixed within an account; weights are fractions summing to 1.0 against a per-account value; a figure Step 1 didn't gather is a question for the advisor rather than a number to fill in.

**If the write fails, say so — never reshape the holdings to make it succeed.** Never drop a position, merge holdings, substitute a proxy the advisor didn't name, or adjust a weight to get past a rejection. Report it with whatever the platform said, skip the analytics for this review, and keep Step 1's data, which never had these constraints. Don't restate the platform's limits here: it enforces them, it changes them, and a copy can only drift toward being wrong. If the platform rejects one account rather than the whole household, offer to leave that account out — with the total visibly adjusted, the same choice as an unresolved position — and analyze the rest. The advisor's call; never reshape the account itself.

**Run the analytics** once the portfolio exists: the allocation, risk and scenario reads, and the platform's fund-health read. Read every result the way @${CLAUDE_PLUGIN_ROOT}/partials/rules/platform-analytics.md says, and fund health the way @${CLAUDE_PLUGIN_ROOT}/partials/rules/fund-health.md says. **Benchmark the risk read to the closest model the allocation read returns** — the benchmarked call returns tracking error and the active contribution behind it, which turns an allocation difference into its impact rather than just naming it. Step 2's reference rule governs every figure.

Fund health goes with the holdings it describes, whichever read returns it — this step's or a further read Step 6 offers — in the drift analysis's Current Allocation section, marked † with one line under the section: *† flagged by [platform]; not a recommendation*.

**The platform's advisory fee colours its net figures.** Its analyses carry an advisor-level fee preference; state it in the Data Note beside the figures, and note where it differs from the net-of-fees basis Step 1's performance already uses. Never write it — changing that preference is a billing action, not an analysis artifact, and is out of scope.

**Fold as three independently-omittable reads** into the drift analysis's Risk & Scenario Analysis section — **Volatility & risk drivers**, **Stress test impact** and **Allocation vs. closest model**. A read that didn't come back is omitted on its own and never drags the other two out.

## Step 3: Model-Portfolio Mapping

**Which model source:** check for BlackRock Advisor Center the same way Step 1
checks for a portfolio platform — your tool list, or a `ToolSearch` by its
name (never guess an `mcp__blackrock__*` prefix), `ListConnectors` only to explain a gap, and
read `enabledInChat` rather than `connected`. If it's connected, source the
model lineup and the chosen model's holdings from it. If it isn't, work from the model definition the advisor supplies
— and if none is supplied, say so and skip the mapping rather than scoring
against an assumed model. **A model from the model-research platform is not
automatically the drift target** — when the household has its own IPS, models
feed only this step's mapping. When Step 2 sourced the target from an
assigned or advisor-selected model, score against that same model here, never
a different one.

**Don't recite the lineup.** The model lineup read returns the firm's entitled models in bulk, and passing that on reads as "I have to evaluate all of these to pick a benchmark." Anchor on the household's actual asset-class split and offer a short shortlist that brackets it, naming what each is for.

**A model you aren't entitled to comes back empty rather than failing.** The holdings read on one outside the firm's entitlement returns no holdings and a zero weight total, with metadata that looks like any other. Check a hydrated target actually carries holdings before scoring against it — a silent zero target produces drift figures that are all wrong in the same direction.

**Its saved library is readable; the synced book of business is not.** The
portfolios and households saved in Advisor Center — ones the advisor built
there, or an earlier session did — are readable over MCP. Accounts synced from
the custodian are the part that isn't: they don't appear in those listings, and
an Advisor Center "household" is a grouping of saved portfolios, not the client
household the CRM knows. So a saved portfolio can be found by name, while a
client household can't be resolved here.
Independent of that: the only writes this skill
makes are the saved portfolio Step 2b builds for the analytics to read and, when
the advisor asks for the comparison, the proposed book Step 4b saves — each under
its own step's rules. Neither is saved without the advisor's agreement (Step 2b). Saving a standalone portfolio, and every proposal or model write, stays
out of scope — never offer to build a proposal, save a model, or change anything
an advisor would deliver to a client.

- If the household is assigned a model, score current holdings against it: matched positions, close substitutes, and orphan positions.
- If no model is assigned, show candidate families and risk profiles from BlackRock's lineup when connected, otherwise ask for the firm's lineup, and let the advisor pick — never select a model or a risk profile for them, and never fall back to stock risk-based sleeves. Until they pick one, leave the mapping out, as above, and carry on with the rest of the review. Present any BlackRock-sourced model or fund suggestion as an option Advisor Center is offering, not as Claude's own recommendation.
- Output a mapping table: current holding → model position → fit (matched / close substitute / orphan). A holding with no counterpart in the model reads "— none in model" in the model-position cell (an orphan), never a substitute you picked for it.

## Step 4: Rebalance Prep

Identify the adjustments that would bring the household back to target, tax-aware. **Don't rebalance for rebalancing's sake** — drift within bands is fine, and tax costs can exceed the benefit; where it's close, show the breakeven. Check pending cash flows (contributions, withdrawals, RMDs) before any sell appears in the plan:
- Rebalance in tax-advantaged accounts first (no tax consequences). If the household has none, say so explicitly in the plan and memo rather than silently skipping this.
- In taxable accounts: avoid realizing large short-term gains; harvest available losses while rebalancing; watch wash sales (30-day window, across every household account whose holdings and transaction history you **actually gathered** — being connected is not the same as being gathered: a held-away account the advisor confirmed exists but never supplied holdings for sits outside that check, and so does a connected account whose feed returned no cost basis or tax-lot detail, the gap Step 1's Addepar note and Completeness check already record). Where the check couldn't reach the whole household, say so plainly: name the accounts it covered and the ones it didn't, and carry that same scope into the memo's wash-sale line rather than a bare "yes". Also flag any proposed sale at a loss paired with a buy of a fund tracking the same or a substantially similar index (for example BND → AGG), for the advisor or tax preparer to confirm. Never call a pairing safe. The 30-day window runs both before and after a sale. Where the holdings source reports that a position reinvests dividends or capital gains, check it for any position the options would sell at a loss. An automatic reinvestment inside the window can make that sale a wash sale. Where the source reports losses already disallowed under the wash-sale rule, mention them.
- Check RMD status before an IRA sell appears in the plan — don't create a distribution shortfall, and prefer using an already-required RMD as the funding source for a needed sale over an unrelated one.
- Where the draft plan sells from a concentrated position with a large embedded gain, note beside that row that the sale realizes the gain and forfeits any step-up in basis at death, for the advisor to weigh against the client's circumstances. Never estimate the client's holding horizon or health, and never let either decide whether a row is drafted.
- Prefer directing pending contributions/cash to underweights over selling
- Respect client restrictions (ESG screens, concentrated/legacy stock, lockups)

**Cash locked for capital calls (alts path):** if a connected system has a tool for the household's upcoming private-fund capital activity, call it before treating cash balances as available — net out committed-but-uncalled capital-call obligations from what counts as deployable cash, same as an illiquid-sleeve band breach is a pacing signal rather than a trade instruction. Surface any near-term call as a flag/context line next to the cash figures it affects, don't silently consume it into the plan. When nothing answers for capital calls — no such tool, one that errors or refuses, or an uploaded export — note that gap once if the household holds private funds, rather than guessing, and whether or not it does, don't read any account's cash as a likely call reserve: Step 2's cash-drag flag stands as written.

**Meeting-intelligence input to the rebalance rationale:** if the meeting-intelligence tool (for example Zocks) is connected, pull its AI results/insights for the household and check whether the potential changes line up with what the client has actually expressed — stated risk tolerance, life events — and with the IPS on file. Flag a mismatch inline against the specific change it bears on (e.g. a risky change against an explicitly stated low risk tolerance, or a life event suggesting the IPS itself may be stale), not as a general blurb at the top of the output. It is a sentiment/context source, never a portfolio book of record.

**Execution feasibility check** before finalizing the plan — flag, don't silently assume:
- Fractional shares: where a computed share count is fractional, note it and suggest whole shares or a dollar-based order, if the custodian supports one.
- Mutual funds: flag that the order is subject to the fund's minimum and daily NAV cutoff — tell the advisor to confirm both with the custodian/fund company, don't assume a number.
- Less-liquid ETFs (international, high-yield, muni): flag that premium/discount to NAV should be checked at time of trade.
- Trading the same security across many households at once (block trading) is out of scope for this skill's single-household design — note it as a known limitation, don't attempt to aggregate.

**Draft rebalance plan:**

| Account | Trade | Security | Shares/$ | What it addresses | Est. Tax Impact |
|---------|-------|----------|----------|-------------------|-----------------|

`What it addresses` says what the trade changes — "brings Fixed Income back inside its band" — never why it should be made; `Trade` reads Buy or Sell. Include totals: estimated realized gains/losses, transaction costs, and before/after drift. An Est. Tax Impact without cost basis for the lot reads "— cost basis not available", never an estimate, and a total that would need it says which rows it leaves out. This table is one draft plan for advisor review — laid out for the advisor to weigh, not advice; the advisor owns suitability and best execution, so present every row that way, never as a recommendation. **One plan, not a menu of approaches:** don't draft a second or a third unless the advisor asks for one, which Step 6's close offers.

**Execution note:** this skill *drafts a rebalance plan*; it never stages, places or executes an order. The plan is a draft for the advisor to weigh, and any orders go through the advisor's own custodian workflow.

## Step 4b: Compare Current Against Proposed — when the advisor asks

Step 4's plan describes a book that doesn't exist yet. This step shows the advisor how it would have behaved against the one that does.

**It runs only when the advisor asks for it.** Saving a draft plan under the client's name before the advisor has weighed it reads as the recommended path, so the comparison waits for them to ask. Step 6's close offers it; this step is what runs when they accept, in the same session, and nothing here is offered a second time once they decline. The allocation Before / After the drift analysis already carries is Step 4's own arithmetic and needs no saved book, so it is written either way.

Don't offer it, and don't run it, when Step 2b didn't run (unless the advisor has since agreed to the save, which runs it first), when the advisor asked for analysis only, or when Step 4 produced no changes worth comparing — a household in band across every sleeve has no proposed book to compare against.

**Save the proposed book as its own portfolio.** Accepting the comparison is the advisor's agreement to this save, because Step 6's offer says it saves one, so don't ask again, even when Step 2b analysed a portfolio already saved and asked nothing. The platform's performance comparison reads saved portfolios, so the proposal has to exist as one: a saved household under `"{Household Name} — Rebalance Review {YYYY-MM-DD} (Proposed)"` — Step 2b's name, suffixed, so the pair reads as one review's two states rather than two unrelated objects in the advisor's library. Build it from Step 4's post-trade weights, resolved the way Step 2b resolved the current book, carrying forward the same proxy and exclusion decisions the advisor already made rather than asking again.

**Run the performance comparison across the two.** Report what it returns: the periods both books have history for, and the difference between them. **Where the shared window is short because a holding was recently added, say so and say how short** — the tool silently narrows to the window both subjects cover, and an eight-month comparison presented as a multi-year one is worse than no comparison at all. Quote what the platform returns rather than recomputing it, and state the advisory fee it applied.

This is history, not prediction. Say so plainly — how the proposed allocation would have behaved over a period that has already happened is not a claim about how it will behave — and carry the same caveat into the Step 5 memo wherever it cites these figures.

Fold it into the drift analysis's Before / After section, alongside the allocation comparison already there.

## Step 5: Rebalance Rationale Memo

Every rebalance gets a memo for the compliance file — it is a books-and-records item. Read `templates/rebalance-rationale-memo.md` in this skill's folder before you write the memo, and keep its section headings and line labels as written. The memo must state: client objective/IPS reference, what drifted and why, what is being changed and what each change addresses, and tax impact considered. Where the household has no tax-advantaged accounts, the memo says so. Why each change serves the client's interest, why the benefits outweigh the costs, and the alternatives weighed are the advisor's own reasons: per the template's §3–§5, write them only as the advisor gave them in this conversation, never as this draft came up with them, and "— advisor to complete" otherwise. Leave the template's Approval table empty — nothing in this review establishes who approved a change, and the advisor and any reviewer the firm requires sign for themselves. Never fill in a name or a date there, and never describe the memo as approved.

## Step 6: Output

Claude never appears in the file in the first person.

Read `templates/drift-analysis.md` before you write, and keep its section headings and line labels as written. Write everything to a markdown file first, opening with the drift analysis in that template's structure — its **Executive Summary** is the top of the file:
- Executive Summary: three or four sentences for the advisor — where the household stands against its reference and the one or two differences that matter most, each framed within or outside that reference and never as good or bad (Step 2). A figure with no reference reads "no stated reference on file", never "typical" or "high". When Step 4 produced a draft rebalance plan, say that it follows and which sleeves it addresses, and nothing about how well they would work or what they would cost. If the advisor shares any of it with a client, run that through **/compliance** first.
- Drift analysis table
- Risk & Scenario Analysis, and Further reads (if Step 2b ran)
- The draft rebalance plan, with tax impact summary, followed directly by the before/after allocation comparison (if Step 4 ran)
- Model mapping table (if Step 3 ran)
- Rebalance rationale memo (using `templates/rebalance-rationale-memo.md`, if Step 5 ran)

**Summary-First Convention:** open the chat response with the same Executive Summary that opens the file — the same sentences, not a paraphrase or a second written for chat — then offer two to four directions to go deeper. The tables stay in the file. **Only offer directions this run can actually deliver** — an analysis-only pass has no plan or memo to go deeper into, a run where Step 2b didn't happen because the platform isn't connected offers the analytics as something that could be run rather than something waiting to be shown, and a run without the advisor's agreement to the save offers neither the analytics nor anything that reads them. The directions and the export question are the reply's closing pair, with nothing between them.

What there is to offer, when this run can deliver it: the three further reads — thematic and factor exposure, concentration and flagged issues, and a wealth projection from the platform's projection read — percentile bands simulated from forward assumptions, labeled as a hypothetical range and never as a forecast or a plan result — on the portfolio Step 2b built; **an alternative approach**, drafted beside the plan already written — contributions only, or a rebalance to the band edge rather than to target; and **comparing current against proposed in Advisor Center**, which runs Step 4b and saves the proposed book as a portfolio of its own, so say so in the offer: *"compare today's book against the proposed one in [platform], which saves the proposed book to your library there as "[name]" (I can't delete it afterwards)"*. Accepting it is the advisor's agreement to that save (Step 4b). Name each plainly and run only what the advisor accepts: a further read is folded into the file's Further reads section and framed as the platform's own finding, an alternative approach goes beside the plan it is an alternative to, and the comparison folds in where Step 4b says. When the ask was meeting-shaped, offer /pre-meeting among them too (see the top of this file).

**Say what you wrote, just before the pair.** Name whatever this run created in a connected system — one saved portfolio, and a second only where the advisor asked for the comparison — plainly, one line each, in the advisor's language rather than the tool's. Name what each is called so the advisor can find it later; this plugin has no tool that deletes it. Say it unprompted, only for writes that happened, and never soften it into asking whether that was alright. It is a report, not a request. When the analytics waited on a save the advisor didn't agree to, nothing was saved. Say this line verbatim in place of the write report: *"[platform]'s risk and stress-test analytics aren't in this review: they run only on a saved portfolio, and nothing was saved there without your OK."* When the platform's security search failed (Step 2b), nothing could be keyed or saved. Say this line verbatim in place of the write report: *"[platform]'s risk and stress-test analytics aren't in this review: its security search failed, so no position could be keyed and nothing was saved."* Those two lines are the only places the review says why the analytics are missing. "Nothing was saved" alone leaves the reason out.

The file carries client portfolio and account data, so it holds what this review needs and nothing more.

**Write the review in the advisor's voice, or in none.** Claude never appears in the file as "I", "me" or "my" — not in the drift analysis, and not in the rationale memo, which is a books-and-records item other people read without this conversation around it. The chat close is a message rather than part of the file, so it isn't covered.

Then ask the advisor whether they'd like what this run wrote in another format: the draft plan exported to Excel and/or the rationale memo converted to Word/PDF, or, on an analysis-only pass, which wrote neither, the drift analysis converted to Word/PDF — don't create those formats unless they ask. **Confirm what an export should cover** before generating it — this review only, or everything in the session. Ask once, and only where there's real ambiguity. In the Excel export, any cell whose text begins with `=`, `+`, `-` or `@` — a security name or note taken from a pasted or uploaded holdings list — is written as a text cell (a leading apostrophe, or the writer's explicit string type), never as a formula.

## Out of Scope

- **No trade execution.** This skill prepares a draft plan for advisor review; it never places an order.
- **No fabricating holdings, lots, or cost basis.** When a connected source doesn't confirm a figure, say so — never fill the gap with an invented number.
- **No stand-in holdings.** No portfolio is saved to the analytics platform on positions the advisor didn't supply, and a proxy for a position that wouldn't resolve is never Claude's own pick — being asked to choose one is not the advisor naming it (Step 2b).
- **No suitability or legal determination.** This skill surfaces drift, tax impact, and what each change addresses for the advisor to weigh — it never states that a portfolio is or isn't suitable. That is what makes every risk and drift figure a within-or-outside-the-reference statement rather than a good-or-bad one (Step 2).
- **No proposals or models saved to the analytics platform**, and no change to its advisory-fee preference. The only writes this skill makes are the saved portfolios its analytics read — the current book, and the proposed one when the advisor asks for the comparison, and only with the advisor's agreement (Steps 2b and 4b).
- **No forecasts.** A performance comparison says how a proposed allocation would have behaved over a period that has already happened; it never says how it will behave (Step 4b).

## Important Notes

A summary; each rule is stated in the step it governs.

- Say up front that the review takes a few minutes, rather than asking whether to proceed (Inputs).
- **Take the advisor's grain literally** — a named account is that account, a household is the household (Inputs).
- **Claude never appears in the file in the first person** (Step 6).
- **A connected system that can't return holdings means ask and stop** — the one exception, among missing sources, to carrying on with the best pass available (Step 1).
- **Every drift, risk and concentration figure carries its governing reference**, named once in the Data Note's form and reused everywhere, framed within/outside it and never good/bad — "no stated reference on file" when there is none (Step 2, carried into Steps 5 and 6).
- **The analytics pass runs when the platform is connected and the advisor agrees to the save it needs** — asked once per conversation, plainly, before the first save; without agreement the review carries on without the analytics, and every save is named in the close (Steps 2b and 6).
- **The current-against-proposed comparison is a direction the advisor asks for**, not part of the pass — it saves the proposed book as a portfolio of its own, and accepting it is agreement to that save; the allocation Before / After is written without one (Steps 4b and 6).
- **Lead the chat response with the Executive Summary**, then offer two to four directions this run can actually deliver — the tables stay in the file (Step 6).
- Don't rebalance for rebalancing's sake — drift within bands is fine; tax costs can exceed the benefit. Show the breakeven when it's close (Step 4).
- Check pending cash flows (contributions, withdrawals, RMDs) before a sell appears in the plan (Step 4).
- All buy/sell output is **a draft for advisor review — one plan for the advisor to weigh, not advice**; an alternative approach is drafted only on request (Steps 4 and 6).
- Document everything: the rationale memo is a books-and-records item; run anything the advisor shares with a client through **/compliance** (Steps 5 and 6).
- Coordinate wash sales across every household account whose holdings and tax-lot detail you actually gathered, and say so when the check couldn't cover them all (Step 4).
- Treat client portfolio and account data as confidential; only include what's needed for this review (Step 6).
