# [Household] — Portfolio Drift Analysis
**Prepared:** [date] · **Advisor:** [name, only as the advisor gave it — otherwise leave this bracket for them] · **Scope:** [analysis only, per advisor request | full rebalance prep — the draft rebalance plan, model mapping and rationale memo follow below]

---

## Executive Summary
[Three or four sentences for the advisor: where the household stands against its reference, and the one or two differences that matter most — each within or outside that reference, never good or bad, or "no stated reference on file" where there is none. Name the reference in the first sentence exactly as the drift table labels it. Where a draft rebalance plan follows, say so in a clause and name the sleeves it addresses, without further detail. No suitability call, and nothing here that the tables below do not support.]

## Data Note
- **Source and as-of:** [system(s) read, and the as-of date each one states]
- **Household total:** [$ amount] — [how it reconciles: every account and asset-class subtotal ties to it, or which ones do not and by how much]
- **View:** [with or without fund lookthrough, and what that changes in the figures below — or "not applicable"]
- **Analytics subject:** [the saved portfolio the analytics read — name and date — or omit when the analytics pass did not run]
- **Performance:** [QTD, YTD, 1yr and 3yr net of fees against the assigned benchmark, as the source states them, a report the advisor uploaded or pasted included — "— pending assigned benchmark" in place of a benchmark return the source does not tie to this household — or "— pending [system]" when nothing connected or supplied gives performance]
- **Figures computed on:** [$ total, and what it excludes: any position proxied or left out at the advisor's direction, named, with its value — or omit when nothing was excluded]
- **Fee basis:** [only when a read carrying the analytics platform's own advisory-fee assumption is included — what that assumption is, and how it differs from the net-of-fees performance above. Omit otherwise.]
- **Reference:** [IPS dated [date] | assigned model [name], as of [date] | target bands the advisor supplied — no IPS on file | advisor-selected illustrative model [name] — not a client IPS | stated tolerance captured [date] by [the meeting-intelligence tool or CRM], quoted: "[as stated]" — context only, no within/outside computed from it | stated numeric tolerance captured [date]: "[as stated]" | no stated reference on file] — *every figure below names its reference in exactly this form.*
- [Any earlier figure this pass superseded, and why — or omit this line]

## Current Allocation
[source, as of [date]]

| Asset Class | Value | % of Household |
|---|---|---|
| | | |
| **Total** | **[$]** | **100%** |

**Fund health:** [the platform's flags, per holding, as returned, each marked † — omit this line when the analytics pass did not run or returned none]
[† flagged by [platform]; not a recommendation — only when a line above carries †]

## Drift vs. [Reference, labelled exactly as in the Data Note]
[Omit this whole section on a run that was only ever a risk or scenario question, with no reference to drift against — the same way Before / After is omitted on an analysis-only pass.]
[One line on how the household's sleeves were mapped onto the reference's, where they did not match one to one — or omit this line.]

| Asset Class | Target % | Current % | Drift | $ Over/Under |
|---|---|---|---|---|
| | | | | |

[Any illiquid sleeve outside its band: a pacing signal, not a trade instruction — it cannot be traded back.]

## Risk & Scenario Analysis
[Analytics pass only. Omit this whole section when that pass did not run — a read that did not happen is omitted, never "pending". Each of the three below is omitted on its own too. Every figure is the platform's own, quoted not recomputed, and paired with the reference the Data Note names.]

**Volatility & risk drivers:** [volatility and the factor, currency, sleeve or position drivers the platform reported — relative risk as the active leg it returned, never two volatilities subtracted] — [within/outside] the [reference, or "no stated reference on file"]

**Stress test impact:** [the scenarios reported, worst first, each one's impact as a fraction and in currency — hypothetical shocks on current holdings, not a forecast] — [within/outside] the [reference]

**Allocation vs. closest model:** [the platform's nearest match — name, equity split, risk profile, link. Its match, not a judgment that the household's split is right.]

## Further reads
[Only the reads the advisor accepted; omit this whole section otherwise, and omit any line they did not ask for. Each is the platform's own finding, never Claude's.]

**Thematic / factor exposure:** [what the read returned]

**Concentration & flagged issues:** [what the read returned — any fund-health flags it returns go on Current Allocation's Fund health line, marked †, not here]

**Wealth projection:** [the percentile bands the platform returned, nominal and real, over the horizon it used — a hypothetical range simulated from forward assumptions, not a forecast or a plan result]

## Draft Rebalance Plan
[Full rebalance prep only — Step 4's plan table and totals. Omit this section on an analysis-only pass.]

**Tax-advantaged accounts first:** [yes | the household has none]

## Before / After
[Full rebalance prep only, directly after the draft plan — omit this section on an analysis-only pass.]

| Asset Class | Target % | Current % | After Draft Plan % |
|---|---|---|---|
| | | | |

**Performance comparison:** [only when the advisor asked for the current-against-proposed comparison and the proposed book was saved — the periods both books have history for, and the difference between them. Say how short the shared window is where a recently-added holding narrowed it. This is how the proposed allocation would have behaved over a period that has already happened, not a claim about how it will behave.]

## Flags
- **Band breaches:** [each sleeve outside its band, by how much — or "none"]
- **Cash drag:** [cash as % of household against the reference's cash sleeve, and any known reason it is held — or "none"]
- **Concentrated positions (above this review's 10%-of-household flag):** [each position, its % and where it is held — within or outside the reference, or "no stated reference on file" — or "none"]
- **Style drift within an asset class:** [what and where — or "none identified"]
- **Reference on file:** [IPS last reviewed [date] against the firm's cadence | no IPS or stated risk tolerance on file — figures above are against [the reference] only]
- **Open data-quality items:** [valuation, timing or reconciliation concerns a reviewer should know before relying on these numbers — or "none identified"]

---
*[Analysis only, per advisor request — model mapping, the draft rebalance plan and the rationale memo were not run this pass. | The model mapping and the rationale memo follow.] Run client-facing excerpts through /compliance before sharing. For internal use.*
