# Rebalance Rationale Memo
**Client/Household:** [name] · **Date:** [date] · **Advisor:** [name, only as the advisor gave it — otherwise leave this bracket for them] · **Prepared by:** [Claude draft — for advisor review]

## 1. Client Objective & IPS Reference
- Stated objective / risk profile: [e.g., Moderate Growth, 70/30, ±5% bands]
- IPS dated: [date] · Last review: [date]
- **Governing reference for the figures below:** [named exactly as the drift analysis's Data Note labels it]

## 2. Trigger for Action
- [ ] Allocation drift beyond IPS bands
- [ ] Cash to deploy / withdrawal to fund
- [ ] Tax-loss harvesting opportunity
- [ ] Model change / strategy update
- [ ] Client-directed request
Details: [what drifted, by how much, and why — market movement, flows, etc.]

## 3. Adjustments & Rationale
| Account | Action | Security | Amount | What it addresses | Advisor's rationale (why this serves the client's interest) |
|---|---|---|---|---|---|
| | | | | [from the draft plan's What it addresses] | [only as the advisor stated it in this conversation — otherwise "— advisor to complete"] |

## 4. Tax & Cost Considerations
- Tax-advantaged accounts rebalanced first: [yes | the household has none]
- Estimated realized gains/losses (ST / LT): [ ]
- Wash sale check performed across household accounts: [yes/no — notes]
- Transaction costs: [ ]
- Why benefits outweigh costs: [only as the advisor stated it in this conversation — otherwise "— advisor to complete"]

## 5. Alternatives Considered
[Only an approach the advisor actually weighed and set aside, and why — for example a rebalance funded from new contributions, a partial rebalance to the band edge, or deferring to the next tax year, where the advisor considered one. Never an alternative this draft invented on their behalf. Nothing weighed yet → "— advisor to complete".]

## 6. Client Restrictions Honored
[ESG screens, concentrated/legacy positions, lockups, other — or "none on file"]

## 6a. Open Data-Quality Items
[Any valuation, timing, or reconciliation concerns flagged during Step 1 that a reviewer should know before relying on this memo's numbers — or "none identified"]

## 7. Approval
| Role | Name | Date |
|---|---|---|
| Advisor | | |
| [Reviewer / CCO if required] | | |

---
*Retain per firm books-and-records policy (Rule 204-2).*
